---
name: claude-automation-recommender
description: Analyze a codebase and recommend Claude Code automations (hooks, subagents, skills, plugins, MCP servers). Use when user asks for automation recommendations, wants to optimize their Claude Code setup, mentions improving Claude Code workflows, asks how to first set up Claude Code for a project, or wants to know what Claude Code features they should use.
tools: Read, Glob, Grep, Bash
---

# Claude Automation Recommender

Analyze codebase patterns to recommend tailored Claude Code automations across all extensibility options.

**This skill is read-only.** It analyzes the codebase and outputs recommendations. It does NOT create or modify any files. Users implement the recommendations themselves or ask Claude separately to help build them.

## Output Guidelines

- **Recommend 1-2 of each type**: Don't overwhelm - surface the top 1-2 most valuable automations per category
- **If user asks for a specific type**: Focus only on that type and provide more options (3-5 recommendations)
- **Go beyond the reference lists**: The reference files contain common patterns, but use web search to find recommendations specific to the codebase's tools, frameworks, and libraries
- **Tell users they can ask for more**: End by noting they can request more recommendations for any specific category

## Automation Types Overview

| Type | Best For |
|------|----------|
| **Hooks** | Automatic actions on tool events (format on save, lint, block edits) |
| **Subagents** | Specialized reviewers/analyzers that run in parallel |
| **Skills** | Packaged expertise, workflows, and repeatable tasks (invoked by Claude or user via `/skill-name`) |
| **Plugins** | Collections of skills that can be installed |
| **MCP Servers** | External tool integrations (databases, APIs, browsers, docs) |

## Workflow

### Phase 1: Codebase Analysis

Gather project context:

```bash
# Detect project type and tools
ls -la package.json pyproject.toml Cargo.toml go.mod pom.xml 2>/dev/null
cat package.json 2>/dev/null | head -50

# Check dependencies for MCP server recommendations
cat package.json 2>/dev/null | grep -E '"(react|vue|angular|next|express|fastapi|django|prisma|supabase|convex|stripe)"'

# Check for existing Claude Code config
ls -la .claude/ CLAUDE.md 2>/dev/null

# Analyze project structure
ls -la src/ app/ lib/ tests/ components/ pages/ api/ 2>/dev/null
```

**Key Indicators to Capture:**

| Category | What to Look For | Informs Recommendations For |
|----------|------------------|----------------------------|
| Language/Framework | package.json, pyproject.toml, import patterns | Hooks, MCP servers |
| Frontend stack | React, Vue, Angular, Next.js | Playwright MCP, frontend skills |
| Backend stack | Express, FastAPI, Django | API documentation tools |
| Database | Prisma, Supabase, Convex, raw SQL | Database / backend MCP servers |
| External APIs | Stripe, OpenAI, AWS SDKs | context7 MCP for docs |
| Testing | Jest, pytest, Playwright configs | Testing hooks, subagents |
| CI/CD | GitHub Actions, CircleCI | GitHub MCP server |
| Issue tracking | Linear, Jira references | Issue tracker MCP |
| Docs patterns | OpenAPI, JSDoc, docstrings | Documentation skills |

### Phase 2: Generate Recommendations

Based on analysis, generate recommendations across all categories:

#### A. MCP Server Recommendations

See [references/mcp-servers.md](references/mcp-servers.md) for detailed patterns.

| Codebase Signal | Recommended MCP Server |
|-----------------|------------------------|
| Uses popular libraries (React, Express, etc.) | **context7** - Live documentation lookup |
| Frontend with UI testing needs | **Playwright** - Browser automation/testing |
| Uses Supabase | **Supabase MCP** - Direct database operations |
| Uses Convex | **Convex MCP** - Live deployment introspection, run queries/mutations, manage env vars and logs |
| PostgreSQL/MySQL database | **Database MCP** - Query and schema tools |
| GitHub repository | **GitHub MCP** - Issues, PRs, actions |
| Uses Linear for issues | **Linear MCP** - Issue management |
| AWS infrastructure | **AWS MCP** - Cloud resource management |
| Slack workspace | **Slack MCP** - Team notifications |
| Memory/context persistence | **Memory MCP** - Cross-session memory |
| Sentry error tracking | **Sentry MCP** - Error investigation |
| Docker containers | **Docker MCP** - Container management |

#### B. Skills Recommendations

See [references/skills-reference.md](references/skills-reference.md) for details.

Create skills in `.claude/skills/<name>/SKILL.md`. Some are also available via plugins:

| Codebase Signal | Skill | Plugin |
|-----------------|-------|--------|
| Building plugins | skill-development | plugin-dev |
| Git commits | commit | commit-commands |
| React/Vue/Angular | frontend-design | frontend-design |
| Automation rules | writing-rules | hookify |
| Feature planning | feature-dev | feature-dev |

**Custom skills to create** (with templates, scripts, examples):

| Codebase Signal | Skill to Create | Invocation |
|-----------------|-----------------|------------|
| API routes | **api-doc** (with OpenAPI template) | Both |
| Database project | **create-migration** (with validation script) | User-only |
| Test suite | **gen-test** (with example tests) | User-only |
| Component library | **new-component** (with templates) | User-only |
| PR workflow | **pr-check** (with checklist) | User-only |
| Releases | **release-notes** (with git context) | User-only |
| Code style | **project-conventions** | Claude-only |
| Onboarding | **setup-dev** (with prereq script) | User-only |

#### C. Hooks Recommendations

See [references/hooks-patterns.md](references/hooks-patterns.md) for configurations.

| Codebase Signal | Recommended Hook |
|-----------------|------------------|
| Prettier configured | PostToolUse: auto-format on edit |
| ESLint/Ruff configured | PostToolUse: auto-lint on edit |
| TypeScript project | PostToolUse: type-check on edit |
| Tests directory exists | PostToolUse: run related tests |
| `.env` files present | PreToolUse: block `.env` edits |
| Lock files present | PreToolUse: block lock file edits |
| Security-sensitive code | PreToolUse: require confirmation |

#### D. Subagent Recommendations

See [references/subagent-templates.md](references/subagent-templates.md) for templates.

| Codebase Signal | Recommended Subagent |
|-----------------|---------------------|
| Large codebase (>500 files) | **code-reviewer** - Parallel code review |
| Auth/payments code | **security-reviewer** - Security audits |
| API project | **api-documenter** - OpenAPI generation |
| Performance critical | **performance-analyzer** - Bottleneck detection |
| Frontend heavy | **ui-reviewer** - Accessibility review |
| Needs more tests | **test-writer** - Test generation |

#### E. Plugin Recommendations

See [references/plugins-reference.md](references/plugins-reference.md) for available plugins.

| Codebase Signal | Recommended Plugin |
|-----------------|-------------------|
| General productivity | **anthropic-agent-skills** - Core skills bundle |
| Document workflows | Install docx, xlsx, pdf skills |
| Frontend development | **frontend-design** plugin |
| Building AI tools | **mcp-builder** for MCP development |

### Phase 3: Output Recommendations Report

Format recommendations clearly. **Only include 1-2 recommendations per category** - the most valuable ones for this specific codebase. Skip categories that aren't relevant.

```markdown
## Claude Code Automation Recommendations

I've analyzed your codebase and identified the top automations for each category. Here are my top 1-2 recommendations per type:

### Codebase Profile
- **Type**: [detected language/runtime]
- **Framework**: [detected framework]
- **Key Libraries**: [relevant libraries detected]

---

### 🔌 MCP Servers

#### context7
**Why**: [specific reason based on detected libraries]
**Install**: `claude mcp add context7`

---

### 🎯 Skills

#### [skill name]
**Why**: [specific reason]
**Create**: `.claude/skills/[name]/SKILL.md`
**Invocation**: User-only / Both / Claude-only
**Also available in**: [plugin-name] plugin (if applicable)
```yaml
---
name: [skill-name]
description: [what it does]
disable-model-invocation: true  # for user-only
---
```

---

### ⚡ Hooks

#### [hook name]
**Why**: [specific reason based on detected config]
**Where**: `.claude/settings.json`

---

### 🤖 Subagents

#### [agent name]
**Why**: [specific reason based on codebase patterns]
**Where**: `.claude/agents/[name].md`

---

**Want more?** Ask for additional recommendations for any specific category (e.g., "show me more MCP server options" or "what other hooks would help?").

**Want help implementing any of these?** Just ask and I can help you set up any of the recommendations above.
```

## Decision Framework

### When to Recommend MCP Servers
- External service integration needed (databases, APIs)
- Documentation lookup for libraries/SDKs
- Browser automation or testing
- Team tool integration (GitHub, Linear, Slack)
- Cloud infrastructure management

### When to Recommend Skills

- Document generation (docx, xlsx, pptx, pdf — also in plugins)
- Frequently repeated prompts or workflows
- Project-specific tasks with arguments
- Applying templates or scripts to tasks (skills can bundle supporting files)
- Quick actions invoked with `/skill-name`
- Workflows that should run in isolation (`context: fork`)

**Invocation control:**
- `disable-model-invocation: true` — User-only (for side effects: deploy, commit, send)
- `user-invocable: false` — Claude-only (for background knowledge)
- Default (omit both) — Both can invoke

### When to Recommend Hooks
- Repetitive post-edit actions (formatting, linting)
- Protection rules (block sensitive file edits)
- Validation checks (tests, type checks)

### When to Recommend Subagents
- Specialized expertise needed (security, performance)
- Parallel review workflows
- Background quality checks

### When to Recommend Plugins
- Need multiple related skills
- Want pre-packaged automation bundles
- Team-wide standardization

---

## Configuration Tips

### MCP Server Setup

**Team sharing**: Check `.mcp.json` into repo so entire team gets same MCP servers

**Debugging**: Use `--mcp-debug` flag to identify configuration issues

**Prerequisites to recommend:**
- GitHub CLI (`gh`) - enables native GitHub operations
- Puppeteer/Playwright CLI - for browser MCP servers

### Headless Mode (for CI/Automation)

Recommend headless Claude for automated pipelines:

```bash
# Pre-commit hook example
claude -p "fix lint errors in src/" --allowedTools Edit,Write

# CI pipeline with structured output
claude -p "<prompt>" --output-format stream-json | your_command
```

### Permissions for Hooks

Configure allowed tools in `.claude/settings.json`:

```json
{
  "permissions": {
    "allow": ["Edit", "Write", "Bash(npm test:*)", "Bash(git commit:*)"]
  }
}
```
